# Classification with Claude

Learn how to use Claude for classification tasks, especially in scenarios with complex business rules and limited training data.

## Contents

- `guide.ipynb`: Main tutorial notebook
- `data/`: Data files for examples and testing
- `evaluation/`: Evaluation scripts using Promptfoo

For evaluation instructions, see `evaluation/README.md`.
